# srt-proxy: SRT's HTTP proxy with an external decider

`srt-proxy` (also `srt proxy`) runs SRT's HTTP proxy on its own, with no
sandboxed child. An embedding host runs the workload elsewhere (a VM, a
container, another sandbox) and points the workload's traffic at the proxy.
Every request the proxy would forward is first decided by a separate
process, the **decider**, which the host also runs. The proxy holds no
policy of its own: a request goes out only when the decider allows it.

This document covers the command line, the decider protocol (version 1),
and the security model.

## Command line

The host starts the proxy with every resource it needs already open, as
inherited file descriptors:

| Flag                                      | What it is                                                                                                                                                                                                                                                                                                                                                                               |
| ----------------------------------------- | ---------------------------------------------------------------------------------------------------------------------------------------------------------------------------------------------------------------------------------------------------------------------------------------------------------------------------------------------------------------------------------------- |
| `--listen-fd <fd>`                        | A listening socket the host bound (a unix socket in a directory only the host can reach, or a TCP socket). The proxy accepts on it.                                                                                                                                                                                                                                                      |
| `--decider-fd <fd>`                       | A bidirectional stream (a socket) to the decider.                                                                                                                                                                                                                                                                                                                                        |
| `--decider-in <fd>`, `--decider-out <fd>` | The same as a pair of pipes, decider-to-proxy and proxy-to-decider.                                                                                                                                                                                                                                                                                                                      |
| `--lifeline-fd <fd>`                      | The read end of a pipe the host holds. When it ends, the proxy shuts down.                                                                                                                                                                                                                                                                                                               |
| `--ca-fd <fd>`                            | The TLS-termination CA (PEM private key and certificate), read to EOF. Without it, every CONNECT is refused.                                                                                                                                                                                                                                                                             |
| `--strip-response-header <names...>`      | Response headers never passed back to the client (for example `set-cookie`).                                                                                                                                                                                                                                                                                                             |
| `--plaintext-header-set`                  | Let allow verdicts set headers on plain-HTTP requests. Off by default, so that a credential never travels in cleartext.                                                                                                                                                                                                                                                                  |
| `--listen <host:port>`                    | Bind a loopback address (`127.0.0.0/8`, `[::1]` or `localhost`) instead of `--listen-fd` (development and tests). Any other address, including an empty host (`:PORT`), is refused at start-up unless `--listen-any-interface` is also given; the listener has no authentication, so with that flag anything that can reach the port can use the proxy, and a warning says so on stderr. |
| `--listen-any-interface`                  | Let `--listen` bind a non-loopback address. No effect on `--listen-fd`: the host owns that socket.                                                                                                                                                                                                                                                                                       |
| `--parent-proxy <url>`                    | Send every allowed request through this `http://` or `https://` proxy, and none directly. See [Behind another proxy](#behind-another-proxy).                                                                                                                                                                                                                                             |
| `--parent-proxy-token-file <path>`        | A regular file that holds a bearer token for that proxy, which must then be `https://` or on loopback.                                                                                                                                                                                                                                                                                   |
| `--basic-credential-class <names...>`     | Credential classes that the proxy sends as HTTP Basic. Their values are the base64 of `user:password`. Every other class goes as a bearer token, except `github` to `github.com`.                                                                                                                                                                                                        |
| `--debug`                                 | Log to stderr.                                                                                                                                                                                                                                                                                                                                                                           |
| `--version`                               | Print one line on stdout, `srt-proxy <version>` (the package version, such as `1.2.3`), and exit 0. Given anywhere on the command line, it is all that happens: no other flag is read or checked, no descriptor is opened and nothing is bound. (`srt proxy --version` is answered by `srt` itself, with the version alone.)                                                             |

A typical host:

```sh
# fd 3: lifeline, fd 4: listening socket, fd 5: decider socket, fd 6: CA pipe
srt-proxy --lifeline-fd 3 --listen-fd 4 --decider-fd 5 --ca-fd 6 \
  --strip-response-header set-cookie set-cookie2
```

`bun run build:srt-proxy` compiles a single executable (with `.env`,
`bunfig.toml`, `tsconfig.json` and `package.json` autoloading off), and
`bun run build:srt-proxy-node` a single-file Node bundle. The proxy needs
Node 22.12 or later (the package's `engines` floor), or Bun 1.4 or
later (1.4.4 with `--parent-proxy`): an older Bun cannot take a handed listening socket
and cannot terminate TLS in-process. Given `--ca-fd`, the proxy refuses to
start there, with
`srt proxy: tlsTerminate needs Node, or Bun 1.4 or later (this is Bun <version>)`
on stderr and exit code 2. Without `--ca-fd`, on a loopback `--listen`, it
serves plain HTTP only and refuses every CONNECT.
Under Node, the two-stream form (`--decider-in`/`--decider-out`) fails at
start on pipes, anonymous or named, with
`decider unavailable: write error: read ENOTCONN` and exit code 2; hand Node
a socket pair, or use the single-descriptor `--decider-fd` form. Bun and the
compiled binary take pipes in either form.

The proxy serves the listener only after the decider's hello has arrived.
It exits when the lifeline ends, when the decider's stream ends or breaks
the protocol, or when the listener fails.

For diagnostics, setting `SRT_PROXY_REPORT_RSS_MS` to a positive integer
N makes the proxy write a line `srt-proxy rss <bytes>`, its resident set
size, to stderr every N milliseconds, for hosts that cannot read another
process's memory use.

The proxy refuses `TRACE` and `TRACK` requests itself with `405` (deny code `method_refused`), on plain HTTP and inside a terminated tunnel, without asking the decider: their response echoes the request, which would return a decider-supplied credential to the client. In practice a `TRACK` request does not get that far: the HTTP parser of Node and of Bun 1.4 rejects it as an unknown method and answers `400` with no deny code before any proxy code runs (under Bun 1.3 the connection is closed without an answer), so the `405` is what a `TRACE` gets, and what a `TRACK` would get on a runtime whose parser let it through. A `need_body` for a `GET`, `HEAD` or `OPTIONS` request that carries a body (a non-zero `Content-Length`, or any chunked content) is refused with `403` (deny code `bodyless_method_body`) and nothing is sent upstream: those methods are judged without their body, so the proxy will not show the decider an empty one and then forward the real one.

### Behind another proxy

With `--parent-proxy`, each allowed request leaves in a CONNECT tunnel
through that proxy, after the decider's header edits and credential are
applied.

- **Nothing goes around it.** There is no fallback when the parent is down,
  `NO_PROXY` is ignored, and plain HTTP is refused.
- **The parent must block private addresses.** It is given the host's name,
  which srt-proxy does not resolve or check.
- **Certificates are verified on both hops.** `NODE_EXTRA_CA_CERTS` must hold
  any private authority that the parent uses, for its listener or to decrypt
  traffic. A parent that decrypts sees the decider's credentials.
- **The token can be renewed.** It is read from its file for each tunnel, and
  sent only to the parent, as `Proxy-Authorization: Bearer`. The file can't
  be a pipe. Renew the token by renaming a new file over the old one, since a
  request that reads a half-written file fails. A bad file at start gets a warning
  on stderr, and requests fail with a 502 until it holds a token.
- **The client is told of a refusal.** The response quotes the parent's
  status line, in its own and in its body.
- **A silent host is given up on.** A request gets a 502 when its host takes
  over 30 seconds for the TLS handshake in an open tunnel.
- **It needs `--ca-fd`.** Without it, every request would be refused, so the
  proxy does not start.
- **On Bun it needs 1.4.4 or later**, which for a compiled executable is the
  Bun that built it. Under an older one the proxy refuses to start with this
  flag, with exit code 2.

## Decider protocol, version 1

### Framing

Each message is a **frame**: a 4-byte big-endian length, then exactly that
many bytes of one UTF-8 JSON object. The object's `t` field names the
message. Every frame is at most 1 MiB except `body`: it carries up to 32 MiB
of request body as base64 in one frame, so it can reach 44 739 302 bytes
(about 42.7 MiB).

Frames are read strictly. Any of these breaks the protocol:

- bytes that are not UTF-8, or a string with a lone surrogate;
- anything but a single JSON object;
- a `null` anywhere, or a duplicate key;
- a field the message does not have;
- an optional field sent empty (`false`, `""`, `{}` or `[]`): optional
  fields are left out instead;
- a header name that is not a lower-case token;
- a control character (other than tab, and including C1 controls) in a
  header value or a reason.

### Hello

The proxy speaks first, with exactly:

```json
{ "t": "hello", "proto": 1 }
```

The decider answers with the same version and the egress lists the proxy
holds requests to:

```json
{
  "t": "hello",
  "proto": 1,
  "allowedDomains": ["api.example.com", "*.example.org"],
  "deniedDomains": []
}
```

List entries are lower-case DNS names, `*.` wildcards of two labels or
more, or IP literals, each with an optional `:port`. A CONNECT to a host
outside the lists (or on the denied list) is refused with 403 without asking
the decider. The hello carries nothing else.

### Requests and verdicts

For each request the proxy sends a `req` and waits for a verdict. Request
ids start at 1 and strictly increase.

```json
{
  "t": "req",
  "id": 7,
  "method": "POST",
  "host": "api.example.com",
  "port": 443,
  "hostHeader": "api.example.com",
  "sni": "api.example.com",
  "path": "/v1/things",
  "query": "limit=10",
  "headers": { "content-type": ["application/json"], "accept": ["*/*"] }
}
```

- An allow that sets headers on a plain-HTTP request (one not read inside a
  TLS-terminated tunnel) is refused: the client gets 403 with
  `X-Deny-Reason: plaintext_header_set` and nothing is sent upstream, so a
  credential never travels in cleartext and a request never goes out without
  a header its allow relied on. Allow such a request without sets, or start
  the proxy with `--plaintext-header-set`. A request frame carries `sni`
  only for a request inside a terminated tunnel whose client sent a server
  name; the field is left out, never sent empty. A frame without `sni` is
  either a plain-HTTP request or a TLS request whose client sent no server
  name (one that connected by IP address, for example). The frame has no
  scheme field, so only `port` can tell the two apart: a missing `sni` is
  not proof of plain HTTP.
- `host` and `port` are the CONNECT target (or the absolute URI's, on the
  plain path). They are canonical: lower-case, with no trailing dot.
- `hostHeader` and `sni` are present when the client sent them.
- `path` and `query` are the request target **as the client spelled it**:
  dot segments and percent escapes are not resolved. A decider that matches
  paths exactly therefore refuses an unusual spelling of an allowed path.
  One that matches by prefix has to refuse dot segments (`..`, `%2e%2e`)
  itself: `/public/../admin` begins with `/public/`, and the upstream may
  resolve it. `query` is left out when there is none.
- `headers` maps each lower-case header name to its values, in order, with
  `Host` apart.

The decider answers with one of:

```json
{"t":"verdict","id":7,"action":"allow",
 "setHeaders":{"x-tenant":["a"]},"removeHeaders":["x-api-key"],
 "cred":"api","credential":"<1-8 KiB of printable ASCII, no spaces>"}
{"t":"verdict","id":7,"action":"deny","status":451,"reason":"not here"}
{"t":"verdict","id":7,"action":"need_body","max":1048576}
```

- **allow**: forward the request, after removing `removeHeaders` and setting
  `setHeaders`. Names match case-insensitively, with `-`, `_` and `.` as one
  character, so every spelling the client sent is removed. An allow may not
  set or remove a framing header (`host`, `content-length`,
  `transfer-encoding`, `connection`, `upgrade`, `te`, `trailer`,
  `keep-alive`, `proxy-connection`), and may not set a credential header
  except through `cred` and `credential`.
- **cred / credential**: a credential for this one request. `cred` names its
  class and `credential` carries the value; both or neither. Every
  credential header the client sent (`authorization`, `proxy-authorization`,
  `cookie`, `x-api-key`, in any spelling) is removed first. The value then
  goes as `Authorization: Bearer <value>`. A class named in
  `--basic-credential-class` goes as `Authorization: Basic <value>` instead,
  and its value is the base64 of `user:password`. A value of class `github`
  for `github.com` goes as HTTP Basic with the user `x-access-token`.
- **deny**: answer the client with `status` (400 to 599) and the optional
  `reason`. Nothing is dialled.
- **need_body**: the decider wants the request body before deciding. The
  proxy sends up to `max` bytes (1 byte to 32 MiB):

  ```json
  { "t": "body", "id": 7, "data": "<base64>", "cut": true }
  ```

  `cut` is present when the body was longer than `max`. The decider then
  answers with an allow or a deny. A request gets one `need_body`; a second
  breaks the protocol. While the proxy is reading the body, the decider may
  end the request with a deny, and nothing else.

### Limits

The proxy never sends a request the decider could not read. A request past
these limits is answered 400 (`X-Deny-Reason: bad_request`) without asking:

| Item                                                           | Limit  |
| -------------------------------------------------------------- | ------ |
| Header values (Host apart; a name with no value counts as one) | 190    |
| Header names and values                                        | 64 KiB |
| `host`, `hostHeader`, `sni`, `path`, each                      | 8 KiB  |
| The whole `req` frame                                          | 1 MiB  |

The same limits apply to an allow's `setHeaders`. An allow's
`removeHeaders` is at most 190 names and 64 KiB, and a reason is at most
1 KiB. A verdict past any limit breaks the protocol. Sizes are counted in
UTF-8 bytes.

### Timeouts and failure

**Fail closed.** A request is forwarded only if a well-formed allow for its
id arrives in time. Everything else refuses it.

- **One timer, the proxy's.** The proxy waits 5 seconds for each verdict,
  then answers the client 503 (`X-Deny-Reason: decider_unavailable`). A late
  verdict for that id is dropped without effect.
- **A protocol violation, in either direction, kills the link.** That covers
  a malformed frame, a verdict for an id nothing waits on, and a second
  `need_body`. Every pending and later request is answered 503, and the
  proxy shuts down.
- **The decider dying** (its stream ends) is handled the same way: pending
  requests get 503, and the proxy exits. It never forwards a request with
  no decider.
- Ids more than 4096 below the newest are forgotten, and late messages for
  them are dropped.

### Refusal codes

After a refusal it generates itself the proxy closes the client connection
once the response is written, although that response still carries
`Connection: keep-alive`. A client should not reuse the connection after a
response with `X-Deny-Reason`, though it may stay open after some of them,
such as `tunnel_required` and the parent proxy's own refusals.

In proxy-only mode, every refusal the proxy answers itself carries
`X-Deny-Reason`:

| Code                   | Status        | When                                                                                                                               |
| ---------------------- | ------------- | ---------------------------------------------------------------------------------------------------------------------------------- |
| `host_not_allowed`     | 403           | A CONNECT or request to a host outside the decider's lists, or one that the parent proxy answered with `403 unlisted`.             |
| `decider`              | the decider's | The decider denied the request.                                                                                                    |
| `decider_unavailable`  | 503           | No verdict in time, or the decider is gone.                                                                                        |
| `bad_request`          | 400           | A request the decider cannot be asked about, a malformed request target, an HTTP/1.1 request without Host, or a head past 2 MiB.   |
| `misdirected`          | 421           | The Host header, the TLS server name or an absolute-form authority does not name the target, or the server name could not be read. |
| `opaque_tunnel`        | 403           | A CONNECT that would not be TLS-terminated (proxy-only mode refuses opaque tunnels).                                               |
| `plaintext_header_set` | 403           | The decider allowed a plain-HTTP request with header sets and `--plaintext-header-set` is off.                                     |
| `bodyless_method_body` | 403           | The decider asked for the body of a `GET`, `HEAD` or `OPTIONS` request that has one.                                               |
| `address_not_allowed`  | 403           | The target resolves only to addresses the proxy may not dial.                                                                      |
| `parent_refused`       | 403           | The parent proxy answered the CONNECT with 407 or any other 403.                                                                   |
| `parent_unavailable`   | 502           | The tunnel did not open for another reason, or failed before a response. The request may have been sent.                           |
| `tunnel_required`      | 403           | With `--parent-proxy`, a request sent without a CONNECT, whatever its method.                                                      |
| `too_many_tunnels`     | 503           | More TLS-terminated tunnels than the limit are open.                                                                               |
| `method_refused`       | 405           | A `TRACE` or `TRACK` request, on plain HTTP or inside a terminated tunnel. The decider is not asked.                               |

## Security model

### Nothing another local process can reach

The proxy accepts only on the socket the host handed in. TLS termination
opens nothing else: a CONNECT tunnel's TLS runs in this process, on the
tunnel's own socket, and the decrypted connection goes to an HTTP server
that never listens. No other process on the host can connect to a tunnel
or reach its decider, credentials or TLS state.

### Nothing is dialled before a verdict

The proxy resolves and connects to an upstream only after an allow. A
denied, refused, timed-out or malformed request leaves the host with no DNS
query and no connection. Before dialling an allowed hostname, the proxy
resolves it once and drops loopback, link-local, metadata, this host's own
addresses and the private ranges (`10/8`, `172.16/12`, `192.168/16`,
`100.64/10`, `fc00::/7`). It then dials the address that passed the check.
With `--parent-proxy`, that check is the parent's.

### What the client cannot do

- **No opaque tunnels**: every CONNECT is TLS-terminated, so the decider
  sees every request.
- **Names are pinned**: the Host header and the TLS server name must name
  the CONNECT target.
- **Spellings are refused, not normalized**: non-ASCII hosts and unusual
  request targets are refused before the decider is asked.
- **Clean requests upstream**: hop-by-hop headers (in any spelling) and
  request trailers never reach the upstream.
- **Credential headers are replaced**: when the decider places a credential,
  the client's own credential headers are removed first.

### Limits and backpressure

The memory and CPU a client can make the proxy spend are bounded by the
limits below, and so is the time a tunnel holds its slot with no request
moving on it. A plain connection has no request-head deadline and no idle
deadline, so a client can hold one open indefinitely by sending nothing or
half a request head; plain connections are not capped in number. The proxy
serves a single sandboxed client, so a client that exhausts its slots denies
service only to itself.

| Resource                                                           | Limit                                                                                                       |
| ------------------------------------------------------------------ | ----------------------------------------------------------------------------------------------------------- |
| TLS-terminated tunnels at once                                     | 256; past it, 503 before the 200                                                                            |
| Time to finish a tunnel's TLS handshake                            | 10 s after the CONNECT; then the tunnel is closed and its slot freed                                        |
| A tunnel with no request on it and nothing queued for its client   | closed 10 s after its ClientHello, or 6 s after its last response (`Keep-Alive: timeout=5`, and 1 s)        |
| A request not all in or held back, a response its client leaves    | the tunnel is closed 300 to 360 s after anything last moved. A whole request may wait for its response      |
| Request head                                                       | 2 MiB                                                                                                       |
| Request body the decider sees (`need_body`)                        | `max`, at most 32 MiB                                                                                       |
| Request bodies held for the decider at once                        | 64 MiB, counting each at its Content-Length or else at `max`; past it, 503 `decider_unavailable`            |
| Frames written to the decider and not yet read by it               | About 117 MiB; past it the decider counts as dead                                                           |
| Buffered request bodies and response queues across all connections | 256 MiB together                                                                                            |
| Per connection                                                     | 1 MiB queued for the client; under Bun, 4 MiB of request body (Node's own backpressure bounds it otherwise) |
| Leaf certificates                                                  | the 256 most recently used names; all share one key, so a new name costs a signature, not a key generation  |

These are fixed in srt-proxy. SRT's full sandbox mode sets the tunnel cap and
the handshake deadline with `network.tlsTerminate.maxTunnels` and
`handshakeTimeoutMs` (see the [README](../README.md#tls-termination)).

A slow upstream holds back the client's upload, and a slow client holds back
the upstream's response, rather than the proxy buffering either. Under Bun,
whose HTTP server for a handed-in connection keeps reading a paused request
and reports room to write while its socket's queue grows, the proxy pauses
the socket and watches the queue itself.

Known limitation: a `body` frame is not chunked. One frame carries the whole
body, up to the largest `max` of 32 MiB (about 43 MiB as base64), and the
proxy holds the body and its frame until the decider has read it, which is
why the bodies held at once are bounded. A `need_body` that would take them
past that budget is refused (`503`, `decider_unavailable`), not queued.

### When the decider dies

Pending requests get 503, and the proxy exits. The host notices through the
proxy's exit, and through its own end of the lifeline and decider streams.
